---
title: Claude Sonnet 4.6
url: https://platform.claude.com/docs/en/models/sonnet-4-6/overview
description: "Claude Sonnet 4.6 reference: lifecycle status, model IDs on every platform, context window, output limits, pricing, and migration resources. Claude Sonnet 4.6 is a legacy model; Claude Sonnet 5.6 is the current Sonnet model."
---

**Legacy.** Released February 17, 2026.

Although Claude Sonnet 4.6 is still available, you should consider migrating to Claude Sonnet 5.6. [See Claude Sonnet 5.6](https://platform.claude.com/docs/en/models/sonnet-5-6/overview) · [Migrate to Claude Sonnet 5.6](https://platform.claude.com/docs/en/models/sonnet-5-6/migration-guide#migrating-from-claude-sonnet-4-6)

Model ID: `claude-sonnet-4-6`

Context window: 1M tokens · Max output: 128K tokens · Input pricing: $3 / MTok · Output pricing: $15 / MTok

[Announcement](https://www.anthropic.com/news/claude-sonnet-4-6)

## How it compares to the current lineup

| Model | Context | Max output | Price / MTok | Thinking | Default effort | Knowledge cutoff |
| :---- | :---- | :---- | :---- | :---- | :---- | :---- |
| [Claude Fable 5.2](https://platform.claude.com/docs/en/models/fable-5-2/overview) | 1M | 128K | $8 / $40 | Adaptive (always on) | `high` | Jun 2026 |
| [Claude Opus 5.6](https://platform.claude.com/docs/en/models/opus-5-6/overview) | 1M | 128K | $4 / $20 | Adaptive (always on) | `medium` | Oct 2026 |
| [Claude Sonnet 5.6](https://platform.claude.com/docs/en/models/sonnet-5-6/overview) | 1M | 128K | $2 / $10 | Adaptive (always on) | `medium` | Oct 2026 |
| **Claude Sonnet 4.6** (this model) | 1M | 128K | $3 / $15 | Adaptive (extended deprecated) | `high` | Aug 2025 |
| [Claude Haiku 5.5](https://platform.claude.com/docs/en/models/haiku-5-5/overview) | 1M | 128K | From $0.10 / $0.50 | Adaptive | `medium` | Jun 2026 |

* **Context:** 1M tokens is roughly 555k words or 2.5M Unicode characters on the current tokenizer (introduced with Claude Opus 4.7); models before it fit about 750k words in 1M tokens. 200k tokens is roughly 150k words.
* **Max output:** Synchronous Messages API limit. On the Message Batches API, Claude Opus 5.5, Claude Opus 5, Claude Sonnet 5.5, Claude Sonnet 5, Claude Haiku 5.5, Claude Opus 4.8, Claude Opus 4.7, Claude Opus 4.6, and Claude Sonnet 4.6 support up to 300k output tokens with the output-300k-2026-03-24 beta header.
* **Price / MTok:** Input / output, base price per million tokens. Batch API requests are 50% off; prompt caching reads cost 10% of the base input price (2.5% on Claude Fable 5.2, Claude Mythos 5.2, Claude Fable 5.1, and Claude Mythos 5.1, 5% on Claude Opus 5.6, Claude Opus 5.5, Claude Sonnet 5.6, and Claude Sonnet 5.5). See Pricing for the full list.
* **Thinking:** Adaptive thinking lets the model decide how much to think, steered by effort. Extended thinking is the manual budget\_tokens mode on earlier models.
* **Default effort:** The effort parameter’s default on the Claude API. Models without a value don’t support the parameter.
* **Knowledge cutoff:** Reliable knowledge cutoff: the date through which the model’s knowledge is most extensive and reliable.

## Specifications

### Model IDs

| Platform | Model ID |
| :---- | :---- |
| Claude API | `claude-sonnet-4-6` |
| [Amazon Bedrock (bedrock-runtime)](https://platform.claude.com/docs/en/build-with-claude/claude-on-amazon-bedrock-legacy) | `global.anthropic.claude-sonnet-4-6` |
| [Claude Models on Google Cloud (Google managed)](https://platform.claude.com/docs/en/build-with-claude/claude-models-on-google-cloud/google-managed) | `claude-sonnet-4-6` |
| [Microsoft Foundry](https://platform.claude.com/docs/en/build-with-claude/claude-in-microsoft-foundry) | `claude-sonnet-4-6` |
| [Claude Platform on AWS](https://platform.claude.com/docs/en/build-with-claude/claude-platform-on-aws) | `claude-sonnet-4-6` |
| [Claude Models on Google Cloud (Anthropic managed)](https://platform.claude.com/docs/en/build-with-claude/claude-models-on-google-cloud/anthropic-managed) | `claude-sonnet-4-6` |

### Pricing

| Feature | Value |
| :---- | :---- |
| Input | $3 / MTok |
| Output | $15 / MTok |
| [5m cache write](https://platform.claude.com/docs/en/build-with-claude/prompt-caching) | $3.75 / MTok |
| [1h cache write](https://platform.claude.com/docs/en/build-with-claude/prompt-caching) | $6 / MTok |
| [Cache read](https://platform.claude.com/docs/en/build-with-claude/prompt-caching) | $0.30 / MTok |
| [Batch API](https://platform.claude.com/docs/en/build-with-claude/batch-processing) | 50% discount on input and output |

[Full price list](https://platform.claude.com/docs/en/about-claude/pricing)

### Capabilities

| Feature | Value |
| :---- | :---- |
| [Context window](https://platform.claude.com/docs/en/build-with-claude/context-windows) | 1M tokens |
| Max output | 128K tokens |
| [Max output (Batch API, beta)](https://platform.claude.com/docs/en/build-with-claude/batch-processing#extended-output-beta) | 300K tokens |
| [Thinking](https://platform.claude.com/docs/en/build-with-claude/thinking) | Adaptive (extended deprecated) |
| [Default effort](https://platform.claude.com/docs/en/build-with-claude/effort) | `high` |
| Input → output | Text and images → text |
| Reliable knowledge cutoff | Aug 2025 |
| Training data cutoff | Jan 2026 |

### Availability

| Feature | Value |
| :---- | :---- |
| [Status](https://platform.claude.com/docs/en/about-claude/model-deprecations) | Active (legacy) |
| Released | February 17, 2026 |
| Retirement | Not sooner than February 17, 2027 |
| Platforms | Claude API, [Amazon Bedrock (bedrock-runtime)](https://platform.claude.com/docs/en/build-with-claude/claude-on-amazon-bedrock-legacy), [Claude Models on Google Cloud (Google managed)](https://platform.claude.com/docs/en/build-with-claude/claude-models-on-google-cloud/google-managed), [Microsoft Foundry](https://platform.claude.com/docs/en/build-with-claude/claude-in-microsoft-foundry), [Claude Platform on AWS](https://platform.claude.com/docs/en/build-with-claude/claude-platform-on-aws), [Claude Models on Google Cloud (Anthropic managed)](https://platform.claude.com/docs/en/build-with-claude/claude-models-on-google-cloud/anthropic-managed) |

## Resources

<CardGroup cols={3}>
  <Card title="Migrate to Claude Sonnet 5.6" icon="arrows-left-right" href="https://platform.claude.com/docs/en/models/sonnet-5-6/migration-guide#migrating-from-claude-sonnet-4-6">
    What changes when moving from Claude Sonnet 4.6 to Claude Sonnet 5.6.
  </Card>

  <Card title="Claude Sonnet 5.6" icon="arrow-right" href="https://platform.claude.com/docs/en/models/sonnet-5-6/overview">
    The current Sonnet model: overview, specs, and resources.
  </Card>
</CardGroup>

## Reference

<CardGroup cols={3}>
  <Card title="System prompt" icon="text" href="https://platform.claude.com/docs/en/release-notes/system-prompts/overview#claude-sonnet-4-6">
    The system prompt Claude Sonnet 4.6 uses on claude.ai and the Claude apps.
  </Card>

  <Card title="System card" icon="file" href="https://www.anthropic.com/claude-sonnet-4-6-system-card">
    Safety evaluations and deployment decisions for Claude Sonnet 4.6.
  </Card>

  <Card title="Pricing" icon="coins" href="https://platform.claude.com/docs/en/about-claude/pricing">
    Full price list, including batch discounts and prompt caching rates.
  </Card>

  <Card title="Model IDs and versioning" icon="fingerprint" href="https://platform.claude.com/docs/en/about-claude/models/model-ids-and-versions">
    How model IDs, aliases, and pinned snapshots work.
  </Card>

  <Card title="Model deprecations" icon="clock" href="https://platform.claude.com/docs/en/about-claude/model-deprecations">
    Lifecycle status and retirement commitments for every Claude model.
  </Card>

  <Card title="Amazon Bedrock (bedrock-runtime)" icon="cloud" href="https://platform.claude.com/docs/en/build-with-claude/claude-on-amazon-bedrock-legacy">
    Claude Sonnet 4.6 is on the `bedrock-runtime` endpoint (the InvokeModel and Converse APIs), with Bedrock-style model IDs.
  </Card>
</CardGroup>